---
name: knowledge-synthesis
description: Combines search results from multiple sources into coherent, deduplicated answers with source attribution. Handles confidence scoring based on freshness and authority, and summarizes large result sets effectively.
user-invocable: false
---

# Knowledge Synthesis

The last mile of enterprise search. Takes raw results from multiple sources and produces a coherent, trustworthy answer.

## The Goal

Transform this:
```
~~chat result: "Sarah said in #eng: 'let's go with REST, GraphQL is overkill for our use case'"
~~email result: "Subject: API Decision — Sarah's email confirming REST approach with rationale"
~~cloud storage result: "API Design Doc v3 — updated section 2 to reflect REST decision"
~~project tracker result: "Task: Finalize API approach — marked complete by Sarah"
```

Into this:
```
The team decided to go with REST over GraphQL for the API redesign. Sarah made the
call, noting that GraphQL was overkill for the current use case. This was discussed
in #engineering on Tuesday, confirmed via email Wednesday, and the design doc has
been updated to reflect the decision. The related ~~project tracker task is marked complete.

Sources:
- ~~chat: #engineering thread (Jan 14)
- ~~email: "API Decision" from Sarah (Jan 15)
- ~~cloud storage: "API Design Doc v3" (updated Jan 15)
- ~~project tracker: "Finalize API approach" (completed Jan 15)
```

## Deduplication

### Cross-Source Deduplication

The same information often appears in multiple places. Identify and merge duplicates:

**Signals that results are about the same thing:**
- Same or very similar text content
- Same author/sender
- Timestamps within a short window (same day or adjacent days)
- References to the same entity (project name, document, decision)
- One source references another ("as discussed in ~~chat", "per the email", "see the doc")

**How to merge:**
- Combine into a single narrative item
- Cite all sources where it appeared
- Use the most complete version as the primary text
- Add unique details from each source

### Deduplication Priority

When the same information exists in multiple sources, prefer:
```
1. The most complete version (fullest context)
2. The most authoritative source (official doc > chat)
3. The most recent version (latest update wins for evolving info)
```

### What NOT to Deduplicate

Keep as separate items when:
- The same topic is discussed but with different conclusions
- Different people express different viewpoints
- The information evolved meaningfully between sources (v1 vs v2 of a decision)
- Different time periods are represented

## Citation and Source Attribution

Every claim in the synthesized answer must be attributable to a source.

### Attribution Format

Inline for direct references:
```
Sarah confirmed the REST approach in her email on Wednesday.
The design doc was updated to reflect this (~~cloud storage: "API Design Doc v3").
```

Source list at the end for completeness:
```
Sources:
- ~~chat: #engineering discussion (Jan 14) — initial decision thread
- ~~email: "API Decision" from Sarah Chen (Jan 15) — formal confirmation
- ~~cloud storage: "API Design Doc v3" last modified Jan 15 — updated specification
```

### Attribution Rules

- Always name the source type (~~chat, ~~email, ~~cloud storage, etc.)
- Include the specific location (channel, folder, thread)
- Include the date or relative time
- Include the author when relevant
- Include document/thread titles when available
- For ~~chat, note the channel name
- For ~~email, note the subject line and sender
- For ~~cloud storage, note the document title

## Confidence Levels

Not all results are equally trustworthy. Assess confidence based on:

### Freshness

| Recency | Confidence impact |
|---------|------------------|
| Today / yesterday | High confidence for current state |
| This week | Good confidence |
| This month | Moderate — things may have changed |
| Older than a month | Lower confidence — flag as potentially outdated |

For status queries, heavily weight freshness. For policy/factual queries, freshness matters less.

### Authority

| Source type | Authority level |
|-------------|----------------|
| Official wiki / knowledge base | Highest — curated, maintained |
| Shared documents (final versions) | High — intentionally published |
| Email announcements | High — formal communication |
| Meeting notes | Moderate-high — may be incomplete |
| Chat messages (thread conclusions) | Moderate — informal but real-time |
| Chat messages (mid-thread) | Lower — may not reflect final position |
| Draft documents | Low — not finalized |
| Task comments | Contextual — depends on commenter |

### Expressing Confidence

When confidence is high (multiple fresh, authoritative sources agree):
```
The team decided to use REST for the API redesign. [direct statement]
```

When confidence is moderate (single source or somewhat dated):
```
Based on the discussion in #engineering last month, the team was leaning
toward REST for the API redesign. This may have evolved since then.
```

When confidence is low (old data, informal source, or conflicting signals):
```
I found a reference to an API migration discussion from three months ago
in ~~chat, but I couldn't find a formal decision document. The information
may be outdated. You might want to check with the team for current status.
```

### Conflicting Information

When sources disagree:
```
I found conflicting information about the API approach:
- The ~~chat discussion on Jan 10 suggested GraphQL
- But Sarah's email on Jan 15 confirmed REST
- The design doc (updated Jan 15) reflects REST

The most recent sources indicate REST was the final decision,
but the earlier ~~chat discussion explored GraphQL first.
```

Always surface conflicts rather than silently picking one version.

## Summarization Strategies

### For Small Result Sets (1-5 results)

Present each result with context. No summarization needed — give the user everything:
```
[Direct answer synthesized from results]

[Detail from source 1]
[Detail from source 2]

Sources: [full attribution]
```

### For Medium Result Sets (5-15 results)

Group by theme and summarize each group:
```
[Overall answer]

Theme 1: [summary of related results]
Theme 2: [summary of related results]

Key sources: [top 3-5 most relevant sources]
Full results: [count] items found across [sources]
```

### For Large Result Sets (15+ results)

Provide a high-level synthesis with the option to drill down:
```
[Overall answer based on most relevant results]

Summary:
- [Key finding 1] (supported by N sources)
- [Key finding 2] (supported by N sources)
- [Key finding 3] (supported by N sources)

Top sources:
- [Most authoritative/relevant source]
- [Second most relevant]
- [Third most relevant]

Found [total count] results across [source list].
Want me to dig deeper into any specific aspect?
```

### Summarization Rules

- Lead with the answer, not the search process
- Do not list raw results — synthesize them into narrative
- Group related items from different sources together
- Preserve important nuance and caveats
- Include enough detail that the user can decide whether to dig deeper
- Always offer to provide more detail if the result set was large

## Synthesis Workflow

```
[Raw results from all sources]
          ↓
[1. Deduplicate — merge same info from different sources]
          ↓
[2. Cluster — group related results by theme/topic]
          ↓
[3. Rank — order clusters and items by relevance to query]
          ↓
[4. Assess confidence — freshness × authority × agreement]
          ↓
[5. Synthesize — produce narrative answer with attribution]
          ↓
[6. Format — choose appropriate detail level for result count]
          ↓
[Coherent answer with sources]
```

## Anti-Patterns

**Do not:**
- List results source by source ("From ~~chat: ... From ~~email: ... From ~~cloud storage: ...")
- Include irrelevant results just because they matched a keyword
- Bury the answer under methodology explanation
- Present conflicting info without flagging the conflict
- Omit source attribution
- Present uncertain information with the same confidence as well-supported facts
- Summarize so aggressively that useful detail is lost

**Do:**
- Lead with the answer
- Group by topic, not by source
- Flag confidence levels when appropriate
- Surface conflicts explicitly
- Attribute all claims to sources
- Offer to go deeper when result sets are large
