---
name: search-strategy
description: Query decomposition and multi-source search orchestration. Breaks natural language questions into targeted searches per source, translates queries into source-specific syntax, ranks results by relevance, and handles ambiguity and fallback strategies.
user-invocable: false
---

# Search Strategy

> If you see unfamiliar placeholders or need to check which tools are connected, see [CONNECTORS.md](../../CONNECTORS.md).

The core intelligence behind enterprise search. Transforms a single natural language question into parallel, source-specific searches and produces ranked, deduplicated results.

## The Goal

Turn this:
```
"What did we decide about the API migration timeline?"
```

Into targeted searches across every connected source:
```
~~chat:  "API migration timeline decision" (semantic) + "API migration" in:#engineering after:2025-01-01
~~knowledge base: semantic search "API migration timeline decision"
~~project tracker:  text search "API migration" in relevant workspace
```

Then synthesize the results into a single coherent answer.

## Query Decomposition

### Step 1: Identify Query Type

Classify the user's question to determine search strategy:

| Query Type | Example | Strategy |
|-----------|---------|----------|
| **Decision** | "What did we decide about X?" | Prioritize conversations (~~chat, email), look for conclusion signals |
| **Status** | "What's the status of Project Y?" | Prioritize recent activity, task trackers, status updates |
| **Document** | "Where's the spec for Z?" | Prioritize Drive, wiki, shared docs |
| **Person** | "Who's working on X?" | Search task assignments, message authors, doc collaborators |
| **Factual** | "What's our policy on X?" | Prioritize wiki, official docs, then confirmatory conversations |
| **Temporal** | "When did X happen?" | Search with broad date range, look for timestamps |
| **Exploratory** | "What do we know about X?" | Broad search across all sources, synthesize |

### Step 2: Extract Search Components

From the query, extract:

- **Keywords**: Core terms that must appear in results
- **Entities**: People, projects, teams, tools (use memory system if available)
- **Intent signals**: Decision words, status words, temporal markers
- **Constraints**: Time ranges, source hints, author filters
- **Negations**: Things to exclude

### Step 3: Generate Sub-Queries Per Source

For each available source, create one or more targeted queries:

**Prefer semantic search** for:
- Conceptual questions ("What do we think about...")
- Questions where exact keywords are unknown
- Exploratory queries

**Prefer keyword search** for:
- Known terms, project names, acronyms
- Exact phrases the user quoted
- Filter-heavy queries (from:, in:, after:)

**Generate multiple query variants** when the topic might be referred to differently:
```
User: "Kubernetes setup"
Queries: "Kubernetes", "k8s", "cluster", "container orchestration"
```

## Source-Specific Query Translation

### ~~chat

**Semantic search** (natural language questions):
```
query: "What is the status of project aurora?"
```

**Keyword search:**
```
query: "project aurora status update"
query: "aurora in:#engineering after:2025-01-15"
query: "from:<@UserID> aurora"
```

**Filter mapping:**
| Enterprise filter | ~~chat syntax |
|------------------|--------------|
| `from:sarah` | `from:sarah` or `from:<@USERID>` |
| `in:engineering` | `in:engineering` |
| `after:2025-01-01` | `after:2025-01-01` |
| `before:2025-02-01` | `before:2025-02-01` |
| `type:thread` | `is:thread` |
| `type:file` | `has:file` |

### ~~knowledge base (Wiki)

**Semantic search** — Use for conceptual queries:
```
descriptive_query: "API migration timeline and decision rationale"
```

**Keyword search** — Use for exact terms:
```
query: "API migration"
query: "\"API migration timeline\""  (exact phrase)
```

### ~~project tracker

**Task search:**
```
text: "API migration"
workspace: [workspace_id]
completed: false  (for status queries)
assignee_any: "me"  (for "my tasks" queries)
```

**Filter mapping:**
| Enterprise filter | ~~project tracker parameter |
|------------------|----------------|
| `from:sarah` | `assignee_any` or `created_by_any` |
| `after:2025-01-01` | `modified_on_after: "2025-01-01"` |
| `type:milestone` | `resource_subtype: "milestone"` |

## Result Ranking

### Relevance Scoring

Score each result on these factors (weighted by query type):

| Factor | Weight (Decision) | Weight (Status) | Weight (Document) | Weight (Factual) |
|--------|-------------------|------------------|--------------------|-------------------|
| Keyword match | 0.3 | 0.2 | 0.4 | 0.3 |
| Freshness | 0.3 | 0.4 | 0.2 | 0.1 |
| Authority | 0.2 | 0.1 | 0.3 | 0.4 |
| Completeness | 0.2 | 0.3 | 0.1 | 0.2 |

### Authority Hierarchy

Depends on query type:

**For factual/policy questions:**
```
Wiki/Official docs > Shared documents > Email announcements > Chat messages
```

**For "what happened" / decision questions:**
```
Meeting notes > Thread conclusions > Email confirmations > Chat messages
```

**For status questions:**
```
Task tracker > Recent chat > Status docs > Email updates
```

## Handling Ambiguity

When a query is ambiguous, prefer asking one focused clarifying question over guessing:

```
Ambiguous: "search for the migration"
→ "I found references to a few migrations. Are you looking for:
   1. The database migration (Project Phoenix)
   2. The cloud migration (AWS → GCP)
   3. The email migration (Exchange → O365)"
```

Only ask for clarification when:
- There are genuinely distinct interpretations that would produce very different results
- The ambiguity would significantly affect which sources to search

Do NOT ask for clarification when:
- The query is clear enough to produce useful results
- Minor ambiguity can be resolved by returning results from multiple interpretations

## Fallback Strategies

When a source is unavailable or returns no results:

1. **Source unavailable**: Skip it, search remaining sources, note the gap
2. **No results from a source**: Try broader query terms, remove date filters, try alternate keywords
3. **All sources return nothing**: Suggest query modifications to the user
4. **Rate limited**: Note the limitation, return results from other sources, suggest retrying later

### Query Broadening

If initial queries return too few results:
```
Original: "PostgreSQL migration Q2 timeline decision"
Broader:  "PostgreSQL migration"
Broader:  "database migration"
Broadest: "migration"
```

Remove constraints in this order:
1. Date filters (search all time)
2. Source/location filters
3. Less important keywords
4. Keep only core entity/topic terms

## Parallel Execution

Always execute searches across sources in parallel, never sequentially. The total search time should be roughly equal to the slowest single source, not the sum of all sources.

```
[User query]
     ↓ decompose
[~~chat query] [~~email query] [~~cloud storage query] [Wiki query] [~~project tracker query]
     ↓            ↓            ↓              ↓            ↓
  (parallel execution)
     ↓
[Merge + Rank + Deduplicate]
     ↓
[Synthesized answer]
```
